# Examples

Each of these examples is a complete configuration that you can copy and run.

## Organization

| Example | What it creates | Credential |
| --- | --- | --- |
| [`quickstart`](organization/quickstart/) | A workspace with one member | `org:admin` profile or Admin API key |
| [`federated-ci`](organization/federated-ci/) | A workspace and a service account that GitHub Actions workflows can act as | `org:admin` profile |
| [`federated-ci-gitlab`](organization/federated-ci-gitlab/) | The same for GitLab pipelines | `org:admin` profile |
| [`federated-ci-hcp-terraform`](organization/federated-ci-hcp-terraform/) | The same for HCP Terraform runs on a self-hosted agent | `org:admin` profile |

## Claude Managed Agents

These examples need an API key or profile for the target workspace, except `bedrock`, which needs AWS credentials.

| Example | What it creates |
| --- | --- |
| [`quickstart`](managed-agents/quickstart/) | An environment and an agent |
| [`scheduled-deployment`](managed-agents/scheduled-deployment/) | An agent that runs on a cron schedule |
| [`coding-agent`](managed-agents/coding-agent/) | An agent with MCP servers, a vault, a skill, a memory store, and a custom tool |
| [`multi-agent-team`](managed-agents/multi-agent-team/) | A coordinator agent with two specialists |
| [`multiple-identities`](managed-agents/multiple-identities/) | Resources under three identities, with aliased provider blocks |
| [`bedrock`](managed-agents/bedrock/) | An agent, a memory store, and a memory on Amazon Bedrock |

## Run an example

[Set up a credential](https://platform.claude.com/docs/en/cli-sdks-libraries/sdks/terraform/authentication), then run:

```bash
cd examples/managed-agents/quickstart
export TF_VAR_organization_id="<organization ID>" # `ant auth status` shows it
terraform init
terraform apply
```

The `bedrock` example takes `aws_account_id`, `aws_region`, and `agent_role_arn` instead of `organization_id`.

State and saved plans contain your configuration in plain text.
See [Keep state and plans safe](https://platform.claude.com/docs/en/cli-sdks-libraries/sdks/terraform/operations#keep-state-and-plans-safe).

The files in `resources/` and `provider/` are the snippets on the reference pages in [`docs`](../docs).
